A closer look at delegation
A closer look at Delegation · 6 min
This video explores the first core competency of AI Fluency: Delegation. We explain that Delegation focuses on deciding what work to do yourself, what to collaborate on with AI, and how to distribute tasks effectively. We go over the three key components of Delegation:
- Problem Awareness: Understanding your goals and the work involved to achieve it
- Platform Awareness: Knowing what different AI systems can do
- Task Delegation: Strategically dividing work between you and AI
We also emphasize why effective Delegation requires both expertise in your field and understanding of AI capabilities —and why it's essential for working effectively and efficiently with AI systems.
Key takeaways
- Delegation is about making thoughtful decisions about what work to do yourself, what to do together with AI, or what to let AI handle independently, and how to distribute those tasks.
- Problem Awareness means clearly understanding your goals and the nature of the work before involving AI.
- Platform Awareness involves understanding the capabilities and limitations of different AI systems.
- Task Delegation is the process of thoughtfully distributing work between humans and AI to leverage the strengths of each.
- Effective delegation requires both domain expertise and an understanding of AI capabilities.
- The goal isn't to automate everything, but to create the most effective human-AI partnership for any given task or goal.
Exercises
Analyze tasks with an AI assistant
Instructions:
-
Pick a simple task from your work or personal life (something fairly small like drafting an email, outlining a presentation, or planning a meeting or event).
-
Start a conversation with Claude
-
With Claude, share the task you are thinking about doing. E.g.
Hi Claude, I'm preparing how to [insert task] and want to discuss with you what a delegation plan may look like for figuring out which parts I should delegate to an AI like you vs. not. Can you help me with this?
-
Together, explore these questions:
- What is the overall vision for the task? What does a good result look like?
- What are the different bits of work needed to get there?
- Which of these bits of work require human expertise, creativity, or judgment?
- Note: When discussing these questions, have an actual conversation! Don't just make statements or list answers. Actually have a chat back and forth—you each may see something the other doesn't!
-
Work together to create a simple delegation plan that uses both your strengths and the AI's strengths.
Reflection
Before moving on, take a moment to consider:
- Think about a recent project where you worked with AI. How might your approach have been different with this Delegation framework in mind?
- What types of tasks in your work or studies do you think would benefit most from AI collaboration?
What's next
In the next lesson, you'll apply what you've learned about Delegation to a multi-step project that you'll work on throughout the rest of this course. You'll select a project that interests you, define your vision for it, break it down into tasks, and create a delegation plan that strategically divides work between you and AI (much like you practiced in this lesson). This project will serve as a practical canvas for applying all the AI Fluency competencies as you progress through the course.