A Closer Look at Discernment
A closer look at Discernment
This video explores Discernment, the AI Fluency competency focused on thoughtfully evaluating AI outputs, processes, and behaviors. We explain that Discernment is the flip side of Description. While Description helps you communicate your intentions clearly, Discernment helps you evaluate whether what you receive meets your needs. The video introduces three types of Discernment:
- Product Discernment: Evaluating the quality of AI outputs
- Process Discernment: Assessing how the AI approached the task
- Performance Discernment: Evaluating how the AI behaved during the interaction itself
Together, these skills help ensure that your AI collaboration remains guided by thoughtful human judgment.
Key takeaways
- Discernment is your ability to thoughtfully evaluate what AI produces, how it produces it, and how it behaves
- Product Discernment focuses on evaluating the quality of actual outputs (accuracy, appropriateness, coherence, relevance)
- Process Discernment involves assessing how the AI arrived at its output, looking for logical errors, attention gaps, or inappropriate reasoning
- Performance Discernment evaluates how the AI behaves within the collaboration process itself, considering whether its communication style is effective for your needs
- Discernment works hand-in-hand with Description in a continuous feedback loop
- Even the most advanced AI systems benefit from human judgment and oversight
Exercises
Expert Discernment: Evaluating AI Responses in Your Domain
Activity Goal
Practice Product, Process, and Performance Discernment by evaluating AI-generated content in a domain where you have expertise, recognizing how your knowledge enhances your ability to critically assess AI outputs.
Instructions
Step 1: Return to Your Area of Expertise
Recall the topic you discussed with Claude in the earlier exercise (Lesson 2, Exercise 2: "Explore something you love"). This was a topic where you had strong knowledge and passion.
Step 2: Ask for Multiple Explanations
Start a new conversation with Claude and ask it to generate three different explanations or analyses about a specific aspect of your expert topic. For example:
- If your topic was photography, you might ask for three different explanations of depth of field
- If your topic was cooking, you might ask for three different analyses of fermentation techniques
- If your topic was history, you might ask for three different perspectives on a specific historical event
Step 3: Apply Your Expert Discernment
Drawing on your expertise, carefully evaluate each explanation provided by Claude:
Product Discernment:
- Which explanation contains the most accurate information?
- Are there any factual errors or misconceptions?
- Is the level of detail appropriate for someone learning about this topic?
Process Discernment:
- Does Claude follow logical reasoning in each explanation?
- Are there gaps in its analysis or thinking process?
- Does Claude make appropriate connections between concepts?
Performance Discernment:
- Was Claude attentive to your specific question and responsive to feedback and direction?
- Is terminology used appropriately for the topic?
- How does the tone and style affect the clarity of the explanation?
Step 4: Provide Feedback and Refinement
Based on your evaluation:
- Identify the strongest explanation and specifically tell Claude specifically why it's effective
- Identify the weakest explanation and provide specific feedback on what makes it problematic
- Work with Claude to create an improved version that addresses the issues you identified
Step 5: Reflection
Discuss with Claude (in the same chat):
- What specific knowledge did you have that allowed you to identify strengths or weaknesses?
- How might someone without your expertise struggle to discern the quality of these explanations?
- What does this experience teach you about the relationship between domain knowledge and effective Discernment?
For a more playful Discernment workout, you might want to try some of the “Game Night” suggestions in the final lesson ("Additional Activities").
Reflection
Before moving on, take a moment to consider:
- Which type of Discernment (Product, Process, or Performance) do you find most challenging to apply, and why?
- How does Discernment complement Description? How do they work together?
- What signals or patterns might indicate that an AI output requires closer scrutiny?
What’s next
In the next lesson, you'll have the opportunity to apply both Description and Discernment skills to your overarching course project. You'll put into practice what you've learned about effectively communicating with AI and critically evaluating its outputs to produce results that leverage the best of both human and AI capabilities.