Loading
In this lessonBy the end, you’ll be able to
  • Apply Description and Discernment skills to a real project
  • Engage in productive Description-Discernment feedback loops
  • Create results through human-AI collaboration that exceed what either could achieve alone

Exercises

Project execution with description-discernment loops

Now it's time to put everything you've learned into practice by working on the project you planned in Lesson 5, using the Description and Discernment skills you've been developing.

Step 1: Review your project plan

  • Pull up the project plan you created in Lesson 5
  • Quickly review your delegation decisions about which tasks would benefit from human expertise, AI capabilities, or collaboration
  • Feel free to refine your plan based on what you've learned since then

Step 2: Prepare your description approach

Start a conversation with Claude and explain the project you'll be working on together. Before diving into execution, plan how you'll approach Description:

  • Product Description: What specific outputs do you need from Claude for each task? What format, style, length, and level of detail are you looking for?
  • Process Description: How should Claude approach each task? Are there specific methods, frameworks, or steps you want it to follow?
  • Performance Description: What kind of collaborative behavior do you want from Claude during this project? Should it be concise or detailed, challenging or supportive, focused on ideas or analysis?

Discuss these questions with Claude to establish clear expectations for your collaboration.

Step 3: Execute your project using description-discernment loops

Now, work through your planned project tasks with Claude. For each task:

  1. Describe what you need clearly, using the Description skills you've learned:
    • Be specific about what you want (Product)
    • Guide how Claude should approach or think about the task (Process)
    • Specify how you want Claude to engage with you during the process (Performance)
  2. Discern the quality of what you receive:
    • Evaluate the output itself (Product Discernment)
    • Assess how Claude approached the task (Process Discernment)
    • Consider if Claude's behavior is most helpful for what you need (Performance Discernment)
  3. Refine based on your discernment:
    • Provide feedback on what worked and what didn't
    • Clarify or adjust your description as needed
    • Request iterations until you're satisfied with the result
  4. Integrate your own expertise and judgment:
    • Add your unique perspective, creativity, or domain knowledge
    • Make the final decisions about what to keep, modify, or discard
    • Take responsibility for the final output

Continue this Description-Discernment loop for each task in your project until completion.

Reflection

Before moving on, take a moment to consider:

  • What patterns did you notice in the types of descriptions that led to the best outcomes?
  • Which required more effort from you: Description or Discernment? Why do you think that was the case?
  • How did your actual project execution compare to your initial plan from Lesson 5? What adjustments did you make along the way?

What's next

In the next lesson, we'll explore the final competency in the AI Fluency Framework: Diligence. While Delegation, Description, and Discernment focus primarily on effectiveness and efficiency, Diligence addresses the ethical and safety aspects of working with AI. You'll learn how to ensure your AI collaborations are responsible, transparent, and accountable.